# Design and Slides in Claude Desktop
Source: https://claude.com/docs/government/desktop/design-and-slides

Make a design or a slide deck in Claude Desktop for Claude for Government, find, export, or delete it, and turn Design and Slides on for your members.

> **Who this is for:** Anyone who uses Claude Desktop in Claude for Government. The last section is for administrators who turn Design and Slides on.

With Design and Slides, you ask Claude for a design or a slide deck. A design can be a mockup, a poster, or a web page, for example. The design or deck opens beside your conversation, and both you and Claude can edit it.

To edit or export a design or deck yourself, you need a mouse or another pointing device. With the keyboard alone, you can ask Claude to create and change one.

> [!NOTE]
>
> Design and Slides are in beta. They are off until [your administrators turn them on](#turn-on-design-and-slides), and they require Claude Desktop 6.6395.0 or later.

## Start a design or deck

Start from one of these places:

* **The Artifacts page**: click **Artifacts** in the sidebar. Under **Make something new**, click the **Design** or **Slides** card. A blank design or deck opens beside a message box, where you tell Claude what to make.
* **The home screen**: in the message box, type `/design` or `/slides`, then what you want, and send the message.
* **An open chat or task, or a project's page**: in Claude Desktop 7.37095.0 or later, type `/design` or `/slides` in the message box of that chat, task, or page, then what you want, and send the message. To get to a project's page, go to **Projects** and click the project's card.

You see the card and the command for each one your administrators turned on.

When Claude asks to create a design or deck, or to save a change to one, click **Create** or **Update**.

To give Claude your brand's colors and type to use, [add a design system on your computer](/docs/third-party/claude-desktop/design-and-slides#add-a-design-system-on-one-computer).

## Find a design or deck again

Click **Artifacts** in the sidebar, then click the design or deck to open it. Designs and decks are kept on your computer, so they are available only there. The zip file that moves your data to another computer [leaves them out](/docs/government/desktop/import#what-the-zip-file-leaves-out), so [export](#export-a-design-or-deck) the ones you want to keep first.

With Cowork, the **Artifacts** page also lists your other artifacts, the interactive pages that Claude builds for you.

## Export a design or deck

Open the design or deck and click **Export**. On Claude Desktop versions earlier than 19.9903.0, click its title first. You can export a design as a web page (HTML) or a PDF, and a deck as either of those or as a PowerPoint file.

## Delete a design or deck

Click **Artifacts** in the sidebar, open the menu on the design or deck, select **Delete**, and confirm.

When you delete the conversation where you made a design or deck, read the confirmation first:

* If it mentions artifacts or is titled **Delete chat**, the designs and decks made in the conversation are deleted too, except, in Claude Desktop 20.3155.0 or later, the ones that you also changed in another conversation.
* Otherwise, they stay on the **Artifacts** page.

## Turn on Design and Slides

1. As a tenant administrator or organization owner, go to **Settings > Config** in the admin portal.
2. Under **Product availability > Artifact types**, expand [**Design**](/docs/government/config/settings#design-in-claude-desktop) or [**Slides**](/docs/government/config/settings#slides-in-claude-desktop), turn on its switch, and click **Save changes**.
3. To turn on both, repeat step 2 for the other setting.

Members get the change when they [restart Claude Desktop](/docs/government/config/overview#when-changes-take-effect). To turn a switch on for some members only, see [Turn a feature on for one group](/docs/government/config/overview#turn-a-feature-on-for-one-group).