# Import your data from Claude for Government Web
Source: https://claude.com/docs/government/desktop/import

Copy your conversations, projects, and files from Claude for Government Web into Claude Desktop, or move your Claude Desktop data to another computer.

> **Who this is for:** Anyone who used Claude for Government Web (the web app) and now uses Claude Desktop connected to Claude for Government, and anyone [moving Claude Desktop to another computer](#move-your-data-to-another-computer).

The import copies your conversations, their attached files, and the projects you created, with their instructions and the files you added to them. Files that other people added to your projects stay behind, and so do files you added to someone else's project.

## Before you begin

<video aria-label="Video walkthrough: Signing in for the first time" />

Video: Signing in for the first time (1 min 19 s). Narrated with an AI-generated voice, with on-screen captions.

> [accordion] Transcript
>
> Your agency sets up Claude Desktop. You sign in with your work account. No separate Claude account is needed.
>
> Open Claude, and select Sign in with your organization.
>
> Claude shows a pairing code and opens your browser.
>
> In the browser, enter your work email and select Continue. Then sign in the way you always do at your agency.
>
> Next comes the system-use notification. Read it, and acknowledge it.
>
> Check that the code in the browser matches the one in Claude, then select Approve.
>
> Go back to Claude. If it asks you to confirm the account, check that the email address is yours, and select Continue.
>
> If Claude asks what kind of work you do, pick a role and select Continue. If a guided setup starts, follow it or select New in the sidebar. On the home screen, type what you need in the message box. The model picker lists the models your organization gives you.
>
> If your organization gives you Code, use it for software work.
>
> If you can sign in but the model picker is empty, ask your organization's owner to check your access.

* **Claude Desktop is up to date.** Update Claude Desktop to 4.29.0 or later and restart it, or ask your IT administrator to update it.
* **You had an account on the web app.** Its work email address must match the one on your account in Claude Desktop.
* **Your computer has enough free disk space.** Plan for 10 GB free.

> **For administrators:** If a member's app is up to date, and its **Import & export** page is missing or says import is off, contact your Anthropic representative. The import needs Claude Desktop to download a component, so on a network that blocks `downloads.claude.ai`, deploy the offline installer described under [Installer and packaging](/docs/government/deploy-desktop/windows-checklist#installer-and-packaging) in the Windows fleet checklist.

## Run the import

<video aria-label="Video walkthrough: Bringing your chats and projects over from Claude for Government Web" />

Video: Bringing your chats and projects over from Claude for Government Web (1 min 56 s). Narrated with an AI-generated voice, with on-screen captions.

> [accordion] Transcript
>
> If you used Claude for Government Web, you can copy your chats and projects into Claude Desktop. First, make sure Claude Desktop is up to date. Your work email in Claude Desktop must be the one you used on the web app.
>
> In Claude Desktop, open Settings, then Import and export, and select Import.
>
> Select Sign in to Claude for Government Web, then Sign in. Claude shows a one-time code and opens a tab in your browser.
>
> In that tab, enter the code from Claude and approve the request. If you are asked to sign in, use your work account. Then go back to Claude.
>
> Check that the email shown is yours, then select Fetch export, and wait while Claude downloads your chats and projects.
>
> Select Continue, review what will be added, then select Import. When it finishes, the dialog reports what came over. Select Done.
>
> Your conversations appear in the sidebar, and your projects under Projects. Projects other people shared with you do not come over.
>
> To continue an imported conversation, send a message. The first time in each one, Claude asks you to confirm. Select Trust and resume.
>
> A project that had instructions shows a notice, and Claude won't follow them until you accept them. Select Review instructions to edit and save them, or select Use as is.
>
> The import only copies. If the import fails, try it again. If it keeps failing or something is missing, ask your administrator.

You start the import yourself from **Settings**, whenever you are ready. If Claude Desktop's home screen shows a **Pick up where you left off in Claude for Government Web** banner, its **Start import** button takes you to the **Import & export** page in **Settings**. If you click **Skip for now** or close the banner, it can come back a few days later, until you run the import or have skipped it a few times. Claude Desktop versions earlier than 2.16120.0 hide the banner permanently after one skip.

**1. Open the import dialog**

In Claude Desktop, open **Settings**, then the **Import & export** page, and click **Import…**.

In organizations that also allow [export and import between computers](#move-your-data-to-another-computer), Claude Desktop 6.6395.0 or later opens the dialog on **Choose where to import from**. The web app import is the **From the web** row. The **From another computer** row is for a [zip file](#export-and-import-the-zip-file).

![Claude Desktop settings with Import and export selected and the Import from Claude dialog open on its Source step, headed Choose where to import from. A From the web row has a Sign in to Claude for Government Web button, and a From another computer row has a Choose file button.](https://mintcdn.com/claude-ai/ArGP1lHk5ekvCwKg/images/government/import/import-choose-source.png?fit=max\&auto=format\&n=ArGP1lHk5ekvCwKg\&q=85\&s=3f94c4a6321bf01c895cd27d0d8c32d9)

The first step of the import dialog, in an organization that has both the web app import and the zip file import.

**2. Sign in and enter the code**

Click **Sign in to Claude for Government Web…**, and in the dialog that opens, click **Sign in**. Claude Desktop shows a one-time code, which expires after a few minutes, and opens a tab in your default browser. In that tab, enter the code and approve the request. If you are asked to sign in, use your work account. Then return to Claude Desktop.

**3. Fetch your export**

Check that the email address shown is your work address, then click **Fetch export** and wait for the download to finish.

**4. Start the import**

Click **Continue**, review what will be added, then click **Import**. The import can take a few minutes.

**5. Check the results**

When the dialog reports what it brought over, click **Done**. Imported conversations appear in the sidebar, and imported projects appear under **Projects**.

## Continue an imported conversation

The first time you send a message in an imported conversation, Claude Desktop shows a **Resume imported session?** prompt. Click **Trust and resume** to continue.

## Review imported project instructions

If a project had instructions, open it after the import. Its page shows a notice that the instructions came from an import, and Claude doesn't follow them until you accept them. Click **Review instructions** to edit and save them, or **Use as is** to accept them unchanged. Claude Desktop versions earlier than 1.25927.0 follow imported instructions straight away.

## Remove an import

To remove an import, open **Settings**, then the **Import & export** page. Under **Import history**, click **Remove** next to the import, or **Remove all** to remove every import listed. Before you confirm, the dialog shows how many conversations and projects it will delete. The files of imported projects stay on your computer, by default in `Claude/Projects` in your home folder, until you delete them yourself.

Removing a [zip file import](#move-your-data-to-another-computer) leaves its other data on your computer, such as memory and skills.

If you ran both the web app import and a zip file import, a conversation that's in both is deleted when you remove the older of the two imports, the lower one under **Import history**. To get it back, run the other import again. If the other import is the web app import, your web app projects then appear twice.

> [!WARNING]
>
> Removing an import also deletes any imported conversation you have continued since, including the new messages, and you cannot undo it.

## Move your data to another computer

<video aria-label="Video walkthrough: Move to a new computer" />

Video: Move to a new computer (2 min 38 s). Narrated with an AI-generated voice, with on-screen captions.

> [accordion] Transcript
>
> If your organization allows it, you can move your Claude Desktop data to a new computer. Both computers need an up-to-date Claude Desktop and the same operating system. On your old computer, open the account menu, then select Settings.
>
> Open the Import and export page. If it has no Export button, update Claude Desktop, then ask your administrator. Select Export, then Export again in the dialog, and choose where to save the zip file. If the export skipped anything, the last screen lists it. The zip file is not encrypted, so keep it private.
>
> Copy the zip file to your new computer, in a way that your organization allows. If you use Code, also copy the folders you work in to the same place on the new computer. Open each one in Code and select Trust workspace. Then, in Settings, under Import and export, select Import, then Choose file.
>
> Pick the zip file, select Continue, then select Import. Claude Desktop asks whether the file is your own export. If you made the file yourself, select Import as my own.
>
> When the import finishes, the dialog reports what came over. Select Done.
>
> Your chats appear in the sidebar, and your projects under Projects.
>
> When you choose Import as my own, your conversations come along, with their files and Claude's memory. If your organization allows them, skills you saved, plugins you uploaded, and scheduled tasks come along, turned off.
>
> Claude won't follow imported project instructions until you accept them.
>
> Some data stays behind, such as sign-ins, connectors, and folders you added to a project or task.
>
> Why not just import from Claude for Government Web? That import brings only what was in the web app, not your work in Claude Desktop.
>
> If you ran the Web import on your old computer, the zip file also carries the chats and projects from the web app.
>
> You can use both imports. If the Web import already ran on the new computer, Claude Desktop lists the projects that are in both. Select Merge into existing, so each project appears once.
>
> To continue an imported chat, send your message. The first time in each one, Claude asks you to confirm. Select Trust and resume to continue.
>
> This is a copy, not a sync. Your data stays on the old computer, so keep that computer until you finish the move.
>
> Delete every copy of the zip file when you no longer need it.

You can export your Claude Desktop data to a zip file and import the file on another computer. Check these requirements first:

* **Your organization allows the move.** In Claude Desktop, **Settings > Import & export** shows an **Export…** button.
* **Both computers run Claude Desktop 6.6395.0 or later**, on the same operating system (macOS, Windows, or Linux).
* **You're signed in to the same tenant on both computers.** A [tenant](/docs/government/overview#tenant) is your agency's Claude for Government deployment.

If your organization doesn't allow the move, ask your IT administrator to [copy your data](/docs/third-party/claude-desktop/move-to-new-device#copy-the-data-to-the-new-device) before you use Claude on the new computer, because the copy replaces any Claude Desktop data already there.

> **For administrators:** A tenant administrator or organization owner goes to **Settings > Config > Product availability** in the admin portal and turns on the [**Export and import between computers**](/docs/government/config/settings#export-and-import-between-computers) switch. Use it in place of the [`claudeAiImport` keys](/docs/third-party/claude-desktop/move-to-new-device#turn-on-export-and-import) that other deployments set. Skills, scheduled tasks, plugins, and local MCP servers each need their own switch on as well: [**Let members create skills**](/docs/government/config/settings#let-members-create-skills), [**Scheduled tasks**](/docs/government/config/settings#scheduled-tasks), [**Let members add their own plugins**](/docs/government/config/settings#let-members-add-their-own-plugins), and [**Let members add their own connectors**](/docs/government/config/settings#let-members-add-their-own-connectors).

### Whose data the zip file holds

The zip file holds the Claude Desktop data of the Windows, macOS, or Linux account you're logged in to, and only what's stored on the computer you export from.

* **Shared computer accounts**: people who log in to a computer with the same account [share one history](/docs/government/security/security-and-data-handling#is-local-history-kept-separate-for-each-organization), so the zip file holds their data too
* **Your tenant**: the zip file carries your tenant's ID as a label, and the import checks that it matches the tenant you're signed in to

### What the zip file includes

> [!WARNING]
>
> The zip file isn't encrypted. Anyone who has it can read it, including any passwords or keys written in your data, such as in a chat, a file, or a local MCP server's arguments.

| Data | What goes in the zip file | Your step on the new computer |
| - | - | - |
| Chats and Cowork tasks | The ones in the date range you select, archived tasks included, with their attached files, output files, and what Claude read from files and connectors | [Trust each one](#continue-an-imported-conversation) the first time you continue it |
| Code sessions | The history of the ones in the date range, archived ones included, without their folders | [Copy and trust each folder](/docs/third-party/claude-desktop/move-to-new-device#import-your-data-on-the-new-device) before you import |
| Projects | Your projects, their instructions, and a project's files if its folder is directly inside Claude Desktop's `Projects` folder, by default `Claude/Projects` in your home folder | [Accept the instructions](#review-imported-project-instructions). To use the files in Chat, [add the folder again and start a new chat](/docs/third-party/claude-desktop/import#make-an-imported-project-folder-readable-in-chat). |
| Memory and preferences | Your memory and some app preferences | None |
| Skills, plugins, and scheduled tasks | Skills you saved, plugins you uploaded, and your scheduled tasks | [Turn on the ones you want](/docs/third-party/claude-desktop/move-to-new-device#turn-on-imported-plugins-skills-and-scheduled-tasks). Each kind imports only if your organization allows it. |
| Local MCP servers | The commands and arguments of servers you added under **Settings > Developer**, if your organization allows them | Click **Add** only if you recognize every command, because the servers start right away. Then [enter their environment variable values again](/docs/third-party/claude-desktop/move-to-new-device#set-up-imported-local-mcp-servers). |

### What the zip file leaves out

The zip file leaves out data such as:

* **Access**: sign-ins and their tokens, connectors, and tool permissions such as **Always allow**
* **Project details**: a project's description, links, and hidden files such as `.env`
* **Other folders**: folders you added to a project or task, apart from their paths
* **Artifacts**: the artifacts that Claude made, apart from the output files that Claude built them from ([export a design or deck](/docs/government/desktop/design-and-slides#export-a-design-or-deck) first to keep it)

A Code session that you started without choosing a folder [doesn't move](/docs/third-party/claude-desktop/move-to-new-device#problems-when-you-move-to-another-device). Before you give up the old computer, save the files you need from these sessions.

For size limits and more detail, see [What a Claude Desktop export moves](/docs/third-party/claude-desktop/move-to-new-device#what-a-claude-desktop-export-moves).

### Export and import the zip file

The import adds to the data on the new computer and replaces nothing. A skill, plugin, local MCP server, or memory note that already has the same name there stays as it is.

1. On the old computer, follow [Export your data from the old device](/docs/third-party/claude-desktop/move-to-new-device#export-your-data-from-the-old-device).
2. On the new computer, follow [Import your data on the new device](/docs/third-party/claude-desktop/move-to-new-device#import-your-data-on-the-new-device). In organizations that also have the [web app import](#run-the-import), the import dialog opens on [**Choose where to import from**](#choose-where-to-import-from). Click **Choose file…** in the **From another computer** row.
3. When Claude Desktop asks whether the file is your own export, click **Import as my own**. **Import sessions only** is for a file that someone else made. Come back to this page if a dialog asks about projects.
4. If the [web app import](#run-the-import) already brought some of the zip file's projects to this computer, another dialog lists them after you click **Import as my own**. Click **Merge into existing** to have each project once. Your answer covers every project listed. Where a file or the instructions differ, the zip file's version goes in a `From the imported file` folder inside the project's folder.
5. If a project that you created yourself on this computer has the same name as one in the zip file, the [**Duplicates** step](/docs/third-party/claude-desktop/import#if-a-project-already-exists) lists it after the import finishes. Click **Keep separate** to keep the imported project whole. In this step, **Merge into existing** moves the imported project's chats and memory into yours. It leaves the files in a folder outside your project, and drops the instructions if your project has its own.

You can run the web app import on the new computer as well. If you clicked **Import as my own**, a conversation that's in both imports appears once. If you continued it on the old computer, it can appear twice: once as it was in the web app, and once with your later messages.

## Troubleshooting

| What you see | Likely cause | What to do |
| - | - | - |
| Your export exceeds the import size limit | You have more data than the import can bring over | Update Claude Desktop to 4.29.0 or later, then run the import again. If you still see this message, contact your administrator, who can ask Anthropic for help |
| The account does not match your organization | You signed in with a different account or organization | Click **Sign in** in the dialog again and use your work account in the browser tab |
| **Settings** has no **Import & export** page, or the page says import is off | Your app is out of date, or Anthropic has not yet enabled the import for your organization | Update Claude Desktop to the latest version. If that doesn't fix it, contact your administrator, who can ask Anthropic to enable it |
| The import dialog has no **Sign in to Claude for Government Web…** button | Anthropic hasn't enabled the web app import for your organization | Contact your administrator, who can ask Anthropic to enable it |
| Not enough disk space to finish the import | The disk filled up during the import | Free up disk space, then run the import again. Conversations that already arrived are skipped |
| You want to export, but the **Import & export** page or its **Export…** button is missing | Your app is out of date, or your organization hasn't turned on export and import | Update Claude Desktop to the latest version. If it's still missing, ask your administrator to turn on **Export and import between computers** |
| That export was made in another organization | The zip file wasn't exported in the tenant you're signed in to | Choose a zip file that was exported in your tenant |
| Not allowed by your organization | Your organization doesn't allow that kind of data | If you need that data, ask your administrator to allow it. Then restart Claude Desktop, import the same zip file again, and click **Import as my own** |
| Your local MCP servers are missing, and the import's last screen doesn't mention them | Your organization didn't allow them when you exported | After your administrator allows them, restart Claude Desktop on both computers, export again, and import the new zip file |
| Cowork tasks from the zip file are missing from the sidebar | You archived them on the old computer, so they arrive archived | Where your Cowork tasks are listed, hover over **Recents** in the sidebar and click the filter icon, **Filter and group recents**. Then select **Status > Archived** |
| Code sessions from the zip file are missing from the sidebar | You archived them on the old computer, so they arrive archived | In the **Code** tab, hover over the heading above the session list and click the **Group and sort** icon. Then click **View all**, then **Archived** |
| An artifact in a chat or task from the zip file opens an empty side panel | The zip file [leaves artifacts out](#what-the-zip-file-leaves-out) | In that chat or task, ask Claude to make the artifact again |
| Your sessions arrived from the zip file, but other data such as memory, skills, and project files didn't | You chose **Import sessions only** when Claude Desktop asked whether the file is your own export | If you still have the zip file, [remove the import](#remove-an-import) named **Claude Desktop export**, which also deletes anything that you added to the imported sessions since. Then [import the same zip file again](#export-and-import-the-zip-file) and click **Import as my own**. If you don't remove the import first, the other data still arrives, but conversations or projects from the web app import can appear twice |

For other problems with a zip file, see [Problems when you move to another device](/docs/third-party/claude-desktop/move-to-new-device#problems-when-you-move-to-another-device). For anything else, try the import again. If it keeps failing, contact your administrator.

## Things to know

* **You can run the web app import again, on this computer or another.** Conversations already there are skipped. For conversations that came in a zip file, see [Export and import the zip file](#export-and-import-the-zip-file). The import brings only what was in the web app, not your work since then in Claude Desktop.
* **Conversations can arrive as Cowork tasks.** If your organization's [settings](/docs/government/config/settings#product-availability) don't give you Chat when you run the import, your conversations are imported as Cowork tasks instead. If Cowork is also off, they don't appear in the sidebar, so ask your administrator for [Cowork](/docs/government/config/settings#cowork-in-claude-desktop). Claude Desktop versions earlier than 1.28929.0 always import them as Cowork tasks.
* **You can't import projects other people shared with you.** You also can't import anything from claude.ai or other AI assistants.
* **In Chat, Claude can't read a folder that the import put on a project until you add the folder to the project again.** For the steps, see [Make an imported project folder readable in Chat](/docs/third-party/claude-desktop/import#make-an-imported-project-folder-readable-in-chat).
* **Claude Desktop has no shared projects.** If your team used one in the web app, see [Replace shared projects from Claude for Government Web](/docs/government/replace-shared-projects).