# Models in Claude Desktop
Source: https://claude.com/docs/government/desktop/models

Switch models in Claude Desktop on Claude for Government, see what the 1M context window does, and find what controls which models you see.

> **Who this is for:** Anyone who uses Claude Desktop in Claude for Government. The last section is for administrators.

The model picker shows which Claude model answers you and lets you switch to another. Which models it lists depends on the [seat tier](/docs/government/account/profile) your organization has assigned to you, so a colleague may see a different list.

If a model leaves your tier, it stops working at once, and the app can show **Access denied** or say that a model isn't available to you. Fully quit and reopen the app to update the picker, then choose another model.

Some models need a newer version of Claude Desktop. If an error says so, or you are missing a model that a colleague on the same seat tier has, update Claude Desktop, or ask your IT administrator to update it.

## Larger context window

The context window is how much of a conversation Claude can keep in view at once, measured in tokens (a token is a short piece of text, roughly a word or part of one). Some models offer a window of about one million tokens (1M), and new conversations and tasks on such a model use it.

> [!NOTE]
>
> Before Claude Desktop 2.31226.0, such a model appears twice. To be sure of the larger window, check that the entry marked **1M context window**, or **1M** in Code, is selected when you start new work.

When a conversation or task gets long, Claude summarizes the earlier part to make room and carries on from the summary, which the app calls compacting. With a 1M window this happens later than with a window of about 200,000 tokens (200K). Until Claude compacts, each message sends the whole conversation, so a longer conversation uses more of your [allowance](/docs/government/account/usage) and responses can take longer to start.

A note that begins **This conversation is long** shows the conversation's size in tokens. You can keep going.

## Fast mode

Claude Code's [fast mode](https://code.claude.com/docs/en/fast-mode) isn't available in Claude for Government.

## Model availability for administrators

The models a member sees come from the **Allowed models** of their [seat tier](/docs/government/org-admin/seat-tiers). Whether a model offers the [1M context window](#larger-context-window) is set by Anthropic for each model rather than in the admin portal. When you change a tier's allowed models, access changes straight away, and the member's model picker shows the change the next time they start Claude Desktop, so have members fully quit and reopen the app after you remove a model.

If your agency holds devices on an older version of Claude Desktop, keep allowing the models that those members use today, because newer models can need a newer version.