# Plugins in Claude Desktop
Source: https://claude.com/docs/government/desktop/plugins

Find, install, create, and remove plugins in Claude Desktop for Claude for Government, and understand what plugins add in this deployment.

> **Who this is for:** Anyone who uses Claude Desktop in Claude for Government and wants to find, install, or create plugins.

A plugin is a package that adds capabilities to Claude in a single step, such as skills, slash commands, sub-agents, and hooks. Plugins work in Cowork and in Code. Skills from your organization's plugins also work in Chat, on Claude Desktop 1.44121.4 or later. [What a Chat conversation can reach](/docs/third-party/claude-desktop/chat#what-a-chat-conversation-can-reach) says what else a plugin adds there.

<video aria-label="Video walkthrough: Connectors, plugins, and skills from your agency" />

Video: Connectors, plugins, and skills from your agency (1 min 31 s). Narrated with an AI-generated voice, with on-screen captions.

[Transcript](/docs/government/desktop/video-walkthroughs#connectors-plugins-and-skills-from-your-agency)

## Find and install plugins

Claude for Government does not include a public plugin marketplace; your administrators add your organization's plugins. Go to **Plugins** in the sidebar. **Your plugins** lists the plugins you have installed, and the list below it has the plugins your administrators have made available to you. To see either list in full, select **Show all** next to it. To install a plugin, open it and click **Add**.

> [!NOTE]
>
> On Claude Desktop versions earlier than 19.9903.0, select **Discover** on that page to see your administrators' plugins. On versions earlier than 18.57950.0, the sidebar item is **Customize**, and your plugins are on its **Plugins** tab. On versions earlier than 18.35363.0, also select the **Organization** tab in **Discover**. On versions earlier than 2.2553.0, **Discover** is called **Browse**.

A plugin your administrators set to install automatically is already installed. A plugin they offer for you to choose stays available until you install it. If a plugin you expect is missing, ask your organization's owner.

If your administrators let you add your own plugins, go to **Plugins** and click **Add** to install a plugin from its `.zip` file or have Claude build one. A plugin you upload or create is added only on the device you are using. Claude Desktop shows a notice reminding you to install only plugins you trust, since uploaded plugins are not controlled by Anthropic.

If your administrators let you create skills but not add your own plugins, the upload and create options under **Add** [add skills](/docs/government/desktop/skills#create-and-manage-skills) only.

If your administrators let you add plugin marketplaces, which are catalogs of plugins from other sources, go to **Plugins** and select **Add > Add marketplace** to add one. Whether a marketplace you add can be downloaded depends on your agency's network and on the settings your administrators choose.

## Manage installed plugins

Go to **Plugins** and open an installed plugin to see what it provides, turn it on or off, or remove it. Plugins you remove stay removed on this device, including ones your administrators set to install automatically.

## What plugins add in Claude for Government

A plugin's hooks run on your machine at defined points during a session. The connectors your administrators provide appear under **Plugins > Connectors**. A plugin can also declare connectors of its own. Whether they connect depends on the settings your administrators choose.