# Skills in Claude Desktop
Source: https://claude.com/docs/government/desktop/skills

Skills in Claude Desktop for Claude for Government: where they come from, how to create and manage your own, and how administrators distribute them.

> **Who this is for:** Anyone who uses Claude Desktop in Claude for Government. The last section is for administrators who distribute skills to members.

A skill is a set of instructions, with optional scripts and resources, that Claude loads when a task matches it, so you can teach Claude a workflow once and reuse it.

## Where skills come from

In Claude for Government, your skills come from these places:

* Skills you create or upload yourself.
* Skills bundled in plugins your administrators deliver, which arrive with the plugin as described in [Plugins in Claude Desktop](/docs/government/desktop/plugins).
* Skills that ship with Claude Desktop for common document tasks, such as working with spreadsheets and presentations, which Claude loads automatically when a task calls for them.

## Create and manage skills

Go to **Plugins > Skills** (**Customize > Skills** on [earlier versions](/docs/government/desktop/plugins#find-and-install-plugins) of Claude Desktop) to see your skills, and to turn the ones you created or uploaded on or off.

If your administrators let you create skills, click **Add** on that page, then select **Create a plugin** to write a skill or **Upload plugin** to upload a skill file. You can also ask Claude to save a workflow as a skill while you work on a task. The [skill authoring guide](/docs/skills/how-to) describes the file format for skills you write yourself.

If you can create skills, you can also turn instructions you already have into one. Give them to Claude in Chat, ask for a file named `SKILL.md`, and select **Save plugin** on the file that Claude shows in the conversation. On Windows, saving or updating a skill this way needs Claude Desktop 4.16336.0 or later.

> [!NOTE]
>
> On Claude Desktop versions earlier than 19.39161.0, select **Create a skill**, **Upload skill**, or **Save skill** instead.

Open a skill you created or uploaded to delete it. These skills are stored on your device, so they are available only there unless you [move them to another computer](/docs/government/desktop/import#move-your-data-to-another-computer).

### If an uploaded skill is missing files

A skill uploaded before Claude Desktop 2.19675.1 kept its instructions (`SKILL.md`) and none of its other files. To get them back, update the app, upload the original file again, and select **Upload and replace**, which overwrites any changes you made to the skill.

## Update a skill in Chat

To change a skill that your administrators delivered, ask them. To change your own skill in Chat, ask Claude for a new version to apply, because it can't edit a saved skill itself:

1. Describe the change. Ask Claude to read the skill's `SKILL.md`, write the whole updated skill to a new file named `SKILL.md`, keep the skill's name, and show you the file.
2. Read the file, select [**Save plugin**](#create-and-manage-skills) or **Update** on it, and confirm. You can't undo the update.

## Change a skill that has several files

When you upload new instructions (`SKILL.md`) for a skill, or save the ones that Claude rewrites in Chat, the skill's other files stay as they are. A `.skill` or `.zip` file that holds several files replaces the whole skill and deletes any file that it leaves out. To change or delete a single file:

1. Go to **Plugins > Skills** (**Customize > Skills** on [earlier versions](/docs/government/desktop/plugins#find-and-install-plugins)), and open the skill. In its three-dot menu, select the item that starts with **Show in**.
2. Open the highlighted folder, and change or delete the file.
3. Go back to Claude Desktop, select **View > Reload** (F5 on Windows), and start a new chat.

## Word, Excel, and PowerPoint files in a skill

In Chat, Claude needs [**Advanced file analysis in Chat**](/docs/government/config/settings#advanced-file-analysis-in-chat) to open Word, Excel, and PowerPoint files in a skill. If Claude says that it can't open one, try again a few minutes later, because part of this feature downloads in the background. If it still can't, ask your administrator. Claude reads text files (`.md` or `.txt`) without this feature, so save reference material as text where the layout doesn't matter.

## Skills for administrators

To distribute a skill to the members you manage, upload it in the admin portal, on its own or in a plugin, as described under [Distribute skills](/docs/government/config/plugins-and-connectors#distribute-skills). Either way, members get the skill in a plugin, so to change or retire the skill, [update or remove the plugin](/docs/government/config/plugins-and-connectors#update-or-remove-a-plugin).

[**Let members create skills**](/docs/government/config/settings#let-members-create-skills) controls whether members can create or upload skills of their own.