# Video walkthroughs for Claude Desktop
Source: https://claude.com/docs/government/desktop/video-walkthroughs

Watch short narrated walkthroughs of signing in to Claude Desktop with Claude for Government, bringing your work over, and finding your way around the app.

> **Who this is for:** Anyone using Claude Desktop connected to Claude for Government. If you set up or manage Claude for Government for your agency, see [Video walkthroughs for administrators](/docs/government/video-walkthroughs) instead.

Each video is one to three minutes long and narrated, with on-screen captions.

## End-user series

The videos run from the first sign-in to getting help.

### Signing in for the first time

Signing in to Claude Desktop with your work account and a pairing code, then a first look at the home screen, the model picker, and Code, which is for software work.

<video aria-label="Video walkthrough: Signing in for the first time" />

Video: Signing in for the first time (1 min 19 s). Narrated with an AI-generated voice, with on-screen captions.

> [accordion] Transcript
>
> Your agency sets up Claude Desktop. You sign in with your work account. No separate Claude account is needed.
>
> Open Claude, and select Sign in with your organization.
>
> Claude shows a pairing code and opens your browser.
>
> In the browser, enter your work email and select Continue. Then sign in the way you always do at your agency.
>
> Next comes the system-use notification. Read it, and acknowledge it.
>
> Check that the code in the browser matches the one in Claude, then select Approve.
>
> Go back to Claude. If it asks you to confirm the account, check that the email address is yours, and select Continue.
>
> If Claude asks what kind of work you do, pick a role and select Continue. If a guided setup starts, follow it or select New in the sidebar. On the home screen, type what you need in the message box. The model picker lists the models your organization gives you.
>
> If your organization gives you Code, use it for software work.
>
> If you can sign in but the model picker is empty, ask your organization's owner to check your access.

### Bringing your chats and projects over from Claude for Government Web

Copying your conversations and projects from Claude for Government Web into Claude Desktop. Read more: [Run the import](/docs/government/desktop/import#run-the-import).

<video aria-label="Video walkthrough: Bringing your chats and projects over from Claude for Government Web" />

Video: Bringing your chats and projects over from Claude for Government Web (1 min 56 s). Narrated with an AI-generated voice, with on-screen captions.

> [accordion] Transcript
>
> If you used Claude for Government Web, you can copy your chats and projects into Claude Desktop. First, make sure Claude Desktop is up to date. Your work email in Claude Desktop must be the one you used on the web app.
>
> In Claude Desktop, open Settings, then Import and export, and select Import.
>
> Select Sign in to Claude for Government Web, then Sign in. Claude shows a one-time code and opens a tab in your browser.
>
> In that tab, enter the code from Claude and approve the request. If you are asked to sign in, use your work account. Then go back to Claude.
>
> Check that the email shown is yours, then select Fetch export, and wait while Claude downloads your chats and projects.
>
> Select Continue, review what will be added, then select Import. When it finishes, the dialog reports what came over. Select Done.
>
> Your conversations appear in the sidebar, and your projects under Projects. Projects other people shared with you do not come over.
>
> To continue an imported conversation, send a message. The first time in each one, Claude asks you to confirm. Select Trust and resume.
>
> A project that had instructions shows a notice, and Claude won't follow them until you accept them. Select Review instructions to edit and save them, or select Use as is.
>
> The import only copies. If the import fails, try it again. If it keeps failing or something is missing, ask your administrator.

### Chat, Cowork, and Code

Asking questions, attaching files, projects, working in your folders, and Code. The first part shows Claude Desktop version 4 or later, and the part from 2:02 covers earlier versions.

<video aria-label="Video walkthrough: Chat, Cowork, and Code" />

Video: Chat, Cowork, and Code (2 min 49 s). Narrated with an AI-generated voice, with on-screen captions.

> [accordion] Transcript
>
> Claude Desktop used to have you choose between Chat, for questions, and Cowork, for work in your folders. In version 4 or later, the home screen has one message box and no choice to make. This video shows version 4 or later first, then earlier versions.
>
> To find your version, open About from the app's menu, and read the number before the first dot.
>
> On the home screen, type what you need in the message box. Your earlier conversations are in the sidebar.
>
> For current information, Claude can search the web, if your organization has turned that on. By default, Claude asks before every search. It shows you the search it wants to run. Select Allow once to run it, or turn it down.
>
> Claude also reads files you attach, such as PDFs and text files. Add one with the plus button and ask for a summary.
>
> Projects keep ongoing work in one place. A project holds your instructions and folders for Claude to read. Open a project and type what you need.
>
> Claude can also work in your folders, though not everyone has this. If you do, select Project or folder under the message box, and add a folder. Claude asks whether it may change files there. Select Allow.
>
> Describe the outcome you want, such as a one-page summary saved in that folder. Claude works through the steps on its own. By default, if it needs another folder, it asks first. When it finishes, the summary is a file in your folder.
>
> If you have Code, select its icon at the top of the sidebar. Code is for software development, and it works directly in the folder you open.
>
> Your organization's settings and your computer decide which of these you have, so a colleague may see something different. If something is missing for you, ask your organization's owner.
>
> Now for versions before version 4. If you see Chat and Cowork, choose one before you type. They are either tabs at the top of the sidebar, next to Code, or a choice in the message box. If you see neither, follow the first part of this video.
>
> Choose Chat for questions, web searches, and attached files. Choose Cowork to work in a folder. If Cowork is a tab, your projects are on that tab. If you can't select Cowork, you don't have it on this computer.
>
> To get the newer home screen, select Check for Updates in the app's menu. If you can't, ask your IT administrator to update the app.

### Connectors, plugins, and skills from your agency

Connecting Microsoft 365, installing plugins your organization offers, and adding a skill, all from **Plugins** in the sidebar. Read more: [Plugins in Claude Desktop](/docs/government/desktop/plugins) and [Skills in Claude Desktop](/docs/government/desktop/skills).

<video aria-label="Video walkthrough: Connectors, plugins, and skills from your agency" />

Video: Connectors, plugins, and skills from your agency (1 min 31 s). Narrated with an AI-generated voice, with on-screen captions.

> [accordion] Transcript
>
> Open Plugins in the sidebar for your plugins, connectors, and skills. Earlier versions call it Customize. A connector lets Claude reach another service.
>
> If your organization has set up Microsoft 365, select the button next to it, and sign in with your Microsoft work account. Claude can then search your mail, calendar, and files, and can read your chats in Teams, reaching only what you can already open.
>
> Claude can search Microsoft 365 without asking you first.
>
> A plugin packages skills and commands. The Plugins page lists the ones already installed. Open one to see its skills and switch it on or off.
>
> From the same page, look through what your organization offers, and install the plugins you want.
>
> A skill teaches Claude one task your way, set up once and reused. If your organization allows it, select Add under Skills to write or upload one.
>
> The skill appears in your list. Skills you add stay on this computer.
>
> Ask for something the skill covers, and Claude can load it on its own.
>
> If something you expect is missing, ask your organization's owner.

### Replacing a shared project

Turning a shared project from Claude for Government Web into a skill, then checking, trying, and sharing the skill. Read more: [Replace shared projects](/docs/government/replace-shared-projects).

<video aria-label="Video walkthrough: Replacing a shared project" />

Video: Replacing a shared project (2 min 30 s). Narrated with an AI-generated voice, with on-screen captions.

> [accordion] Transcript
>
> Claude Desktop connected to Claude for Government has no shared projects. To give your team what a shared project held in the web app, turn its instructions into a skill, and put its reference files in a shared folder. Follow your agency's policies for sharing data.
>
> The person who created the project makes the skill. First, import the project, accept its instructions, and make its files readable. The docs page Replace shared projects has those steps, and the prompt you need next.
>
> Open the project, and paste the prompt in the message box. Attach any files that your teammates added to the project, then send it.
>
> Claude lists the project's steps, rules, and files, and asks you questions. Say what to keep. Don't type passwords or private details.
>
> Claude then writes the skill as a file and suggests test requests. Select the Save button on the file.
>
> Read the skill before you share it. Open Plugins, then Skills. Open the skill, and review its description and all of its instructions. Check that the steps match how your team works, that it holds no passwords or private details, and that your agency's policies allow sharing it.
>
> Next, try it. In a new conversation outside the project, send one of Claude's test requests. Look for the skill's name in the steps of the reply, and expand the steps if they are collapsed. If the name isn't there, make the skill's description more specific, and try again.
>
> To share the skill, open it again. In its menu, select the item that starts with Show in, and copy the skill's folder. Send the skill file from that copy to your teammates, or to an administrator, who can deliver it in a plugin.
>
> Each teammate reads the whole file. Then, under Skills, they select Add, and upload it.
>
> Put the reference files in a OneDrive or SharePoint folder that the whole team can open. With Microsoft 365 connected, Claude can read and search the files that each person can already open.
>
> A skill applies only when a task matches it, or when you select it. If your team needs its instructions in every conversation, each person can keep a copy of the project instead. The docs page shows how.

### Your account, usage limits, and getting help

The **Account**, **Usage**, and **Sessions** pages, signing in again after an idle timeout, the [diagnostic report](/docs/government/account/overview#make-a-diagnostic-report), and who to ask for what. Read more: [Your account](/docs/government/account/overview).

<video aria-label="Video walkthrough: Your account, usage limits, and getting help" />

Video: Your account, usage limits, and getting help (1 min 16 s). Narrated with an AI-generated voice, with on-screen captions.

> [accordion] Transcript
>
> Your account pages are in the web portal. In a browser, open your agency's Claude for Government address followed by /gateway, and sign in. Account shows who you are and what access you have.
>
> Usage shows how much of your allowance you have used, and when it resets. If a limit fills, your access pauses until it resets.
>
> Sessions lists every place you are signed in. To sign one out, select Sign out on its row.
>
> In the app, your session ends after a period of inactivity that your agency sets. Claude Desktop then asks you to sign in again.
>
> Select the Sign in again button. Your browser opens. Finish signing in there, and the app reconnects. Your chats stay on your computer.
>
> If something isn't working, your help desk may ask for a diagnostic report. In Claude Desktop, you make one from the Help menu, under Troubleshooting.
>
> Export it to a file, then review it before you attach it to your ticket, so you know what you are sharing.
>
> Ask your organization's owner about your access or allowance, and your IT help desk about the app.

## Optional features

This video covers a feature that your administrator can turn on.

### Move to a new computer

Exporting your Claude Desktop data to a zip file on your old computer, importing it on your new one, what comes along, and when to use the Web import as well. Read more: [Move your data to another computer](/docs/government/desktop/import#move-your-data-to-another-computer).

<video aria-label="Video walkthrough: Move to a new computer" />

Video: Move to a new computer (2 min 38 s). Narrated with an AI-generated voice, with on-screen captions.

> [accordion] Transcript
>
> If your organization allows it, you can move your Claude Desktop data to a new computer. Both computers need an up-to-date Claude Desktop and the same operating system. On your old computer, open the account menu, then select Settings.
>
> Open the Import and export page. If it has no Export button, update Claude Desktop, then ask your administrator. Select Export, then Export again in the dialog, and choose where to save the zip file. If the export skipped anything, the last screen lists it. The zip file is not encrypted, so keep it private.
>
> Copy the zip file to your new computer, in a way that your organization allows. If you use Code, also copy the folders you work in to the same place on the new computer. Open each one in Code and select Trust workspace. Then, in Settings, under Import and export, select Import, then Choose file.
>
> Pick the zip file, select Continue, then select Import. Claude Desktop asks whether the file is your own export. If you made the file yourself, select Import as my own.
>
> When the import finishes, the dialog reports what came over. Select Done.
>
> Your chats appear in the sidebar, and your projects under Projects.
>
> When you choose Import as my own, your conversations come along, with their files and Claude's memory. If your organization allows them, skills you saved, plugins you uploaded, and scheduled tasks come along, turned off.
>
> Claude won't follow imported project instructions until you accept them.
>
> Some data stays behind, such as sign-ins, connectors, and folders you added to a project or task.
>
> Why not just import from Claude for Government Web? That import brings only what was in the web app, not your work in Claude Desktop.
>
> If you ran the Web import on your old computer, the zip file also carries the chats and projects from the web app.
>
> You can use both imports. If the Web import already ran on the new computer, Claude Desktop lists the projects that are in both. Select Merge into existing, so each project appears once.
>
> To continue an imported chat, send your message. The first time in each one, Claude asks you to confirm. Select Trust and resume to continue.
>
> This is a copy, not a sync. Your data stays on the old computer, so keep that computer until you finish the move.
>
> Delete every copy of the zip file when you no longer need it.